# cma-dispatcher

`cma-dispatcher` runs once per CMA environment per Kubernetes namespace.
It polls the environment's work queue with the environment key, gives each session its own sandbox pod through [Kubernetes Agent Sandbox](https://github.com/kubernetes-sigs/agent-sandbox), hands that pod the work item's secret payload (which embeds the session-scoped token), and acks the work item only after the pod has collected it.
Only the dispatcher ever holds the environment key, and a sandbox pod's `worker` container holds nothing the dispatcher accepts.

How a session gets its Sandbox, and how its pod proves its identity, depends on `-claim-mode`.
On the claim path (`sandbox_claim`) the dispatcher creates a SandboxClaim and the pod authenticates with a projected service-account token the dispatcher verifies with a Kubernetes TokenReview.
The GKE add-on serves SandboxClaims, but its admission policy bans every kubelet-issued credential in a sandbox pod, so it needs the direct path.
On the direct path (`direct`) the dispatcher creates the Sandbox directly, with a fresh per-sandbox nonce in a Secret only the fetch container reads, through an env valueFrom; the pod presents that nonce, and the dispatcher accepts it only from the address of the sandbox's own Running pod.

## Build

```sh
cd sandboxes
go build -o bin/cma-dispatcher ./dispatcher/cmd/cma-dispatcher
go test ./...
```

## Run

`cma-dispatcher` (or `cma-dispatcher serve`) runs the loop.
It exits non-zero at startup unless `work/stats` succeeds for `ANTHROPIC_ENVIRONMENT_ID` at `ANTHROPIC_BASE_URL`; it never retries against another host.
Both subcommands refuse, before any request, an `ANTHROPIC_BASE_URL` that is not a URL with a host, or that has an `@` after a `/`, `?` or `#`, and do not show its value.
The dispatcher's own requests leave out a user name and password written ahead of the host, so an error that quotes a request's URL does not hold them.
Sandboxes are handed the URL whole.
In a user name or password, write `/` as `%2F`, `?` as `%3F` and `#` as `%23`, because a raw one ends the host: `http://user:123/rest@host` reads as the host `user` and the port 123.
After the host, write `@` as `%40`: `http://host/@tenant` is refused too, because its host cannot be told from such a user name.
It then lists every SandboxClaim carrying `anthropic.com/session-id`, deletes the ones whose session the API reports terminated or missing, and starts polling.
Each claim it keeps is picked up from where the previous process left it.
Only the pod the claim's last recorded handoff went to can be running the session's work: if that pod's worker has exited since, the sandbox is suspended, and if it is still running, the pod is watched.
Any other claim is watched as awaiting the session's next pod: one whose pod is gone, has not started its worker, or is not that pod, and one with no recorded handoff, whose work item was never collected.
When that next pod appears, the exit rule of step 5 below applies, and the redelivered work item resumes the suspended sandbox.
This runs once per process, so reads are retried and a failed suspend keeps the watch: a session dropped here would stay unwatched for the life of the process.

`cma-dispatcher preflight` runs the install checks below with your own kubeconfig and exits non-zero with one sentence per failure.

`cma-dispatcher -version` prints its version and exits before it loads its configuration. It needs no environment key or cluster. `serve` logs the same version in its first log line.
Configuration comes from the environment (one Kubernetes Secret) plus flags; every configuration flag's default is the `CMA_DISPATCHER_*` variable of the same name, so the chart can set either.

| Variable | Flag | Default | Meaning |
|---|---|---|---|
| `ANTHROPIC_ENVIRONMENT_KEY` | — | required | environment key |
| `ANTHROPIC_ENVIRONMENT_ID` | — | required | environment the dispatcher serves |
| `ANTHROPIC_BASE_URL` | — | required | `https://api.anthropic.com` or a custom API base URL |
| `CMA_DISPATCHER_NAMESPACE` | `-namespace` | service-account mount | namespace of the sandboxes |
| `CMA_DISPATCHER_API_VERSION` | `-api-version` | `v1beta1` | `agents.x-k8s.io` version: `v1beta1`, `v1alpha1`, or `auto` to ask the cluster at start, which needs `-claim-mode` |
| `CMA_DISPATCHER_CLAIM_MODE` | `-claim-mode` | `direct` under `v1alpha1`, else `sandbox_claim` | `sandbox_claim` takes a Sandbox from the warm pool through a SandboxClaim, and is refused under `v1alpha1`; `direct` creates it with no claim, for a cluster that bans projected tokens in a sandbox |
| `CMA_DISPATCHER_SANDBOX_TEMPLATE` | `-sandbox-template` | `cma-sandbox` | SandboxTemplate the direct path builds Sandboxes from |
| `CMA_DISPATCHER_WARM_POOL` | `-warm-pool` | `cma-sandbox` | SandboxWarmPool claims check out from |
| `CMA_DISPATCHER_SANDBOX_SERVICE_ACCOUNT` | `-sandbox-service-account` | `cma-sandbox` | ServiceAccount of the sandbox pods; `default` is refused |
| `CMA_DISPATCHER_TOKEN_AUDIENCE` | `-token-audience` | `cma-dispatcher` | audience of the pods' projected tokens |
| `CMA_DISPATCHER_LISTEN` | `-listen` | `:8443` | HTTPS listen address |
| `CMA_DISPATCHER_TLS_CERT_FILE` / `_KEY_FILE` | `-tls-cert-file` / `-tls-key-file` | `/etc/cma-dispatcher/tls/tls.{crt,key}` | serving certificate |
| `CMA_DISPATCHER_API_REQUEST_TIMEOUT` | `-api-request-timeout` | `30s` | time one CMA API request may take before it fails |
| `CMA_DISPATCHER_HANDOFF_WAIT` | `-handoff-wait` | `120s` | time for a session to reach a running pod that collects its work item; the queue's reclaim window is twice this |
| `CMA_DISPATCHER_SWEEP_INTERVAL` | `-sweep-interval` | `5m` | how often sandboxes are checked against the API |
| `CMA_DISPATCHER_RETENTION_DAYS` | `-retention-days` | `0` (off) | delete suspended sandboxes idle longer than this |
| `CMA_DISPATCHER_WORKSPACE_CLAIM_SIZE` | `-workspace-claim-size` | `10Gi` | direct path: size of each session's `/workspace` claim; `0` backs `/workspace` with an emptyDir a suspend discards |
| `CMA_DISPATCHER_WORKSPACE_STORAGE_CLASS` | `-workspace-storage-class` | empty (cluster default) | direct path: StorageClass of that claim |
| `CMA_DISPATCHER_MAX_CONCURRENT_HANDOFFS` | `-max-concurrent-handoffs` | `0` | sessions provisioned at once; `0` reads the warm pool's replicas, or 8 when that fails |
| `CMA_DISPATCHER_LOG_FORMAT` | `-log-format` | `text` | `text` or `json` |
| `CMA_DISPATCHER_DISPATCHER_SERVICE_ACCOUNT`, `CMA_DISPATCHER_DEPLOYMENT`, `CMA_DISPATCHER_SERVICE_HOST`, `CMA_DISPATCHER_SKIP_NETWORK_PROBE` | same names | `cma-dispatcher`, `cma-dispatcher`, `cma-dispatcher:8443`, `false` | preflight only |

Do not set `http2debug=1` or `http2debug=2` in `GODEBUG` wherever the dispatcher runs with real credentials.
With either value, Go writes to standard error each header of every HTTP/2 request the dispatcher sends, values included.
It also writes up to 256 bytes of each HTTP/2 body chunk the dispatcher receives.
The environment key, the Kubernetes token and work item secrets from the CMA API can then reach the log.
Under `preflight` the Kubernetes token is your kubeconfig's, if it uses one.
With `http2debug=2`, Go also writes each header the dispatcher receives and up to 256 bytes of each body chunk it sends.
Pod tokens and assignment nonces, and the start of each work item the dispatcher hands out, can then reach the log too.
While the setting is on, `serve` and `preflight` each log a line like this at startup:

```
level=WARN msg="GODEBUG http2debug is on: the HTTP/2 debug lines on standard error can include credentials from headers and bodies; remove http2debug from GODEBUG wherever real credentials are in use"
```

## What one work item does

1. The session handle's name is derived from the session id: lowercased, non-alphanumeric runs replaced by `-`, cut so that twelve hex digits of `sha256(session id)` still fit a 63-character label. This names the SandboxClaim on the claim path and the Sandbox itself on the direct path.
2. The handle is created with labels `anthropic.com/session-id` and `app.kubernetes.io/managed-by: cma-dispatcher`, and no lifetime that would delete the session's volume. An existing handle is reused only when it carries both labels for this session; a suspended Sandbox is set back to running. On the direct path the Sandbox is created from the template, its fetch container reading a per-sandbox nonce Secret the Sandbox owns; an existing Sandbox is reused only while the dispatcher still holds its nonce. After a restart the dispatcher holds no nonces and may not read Secrets back. While such a Sandbox's pod still exists the handoff fails and the work item redelivers, since the pod may be running a turn. Once the pod is gone, a Sandbox with no recorded handoff and no stored workspace claim is deleted so the next handoff recreates it; one stored with a claim, or past its first collection, is kept and re-armed: the dispatcher suspends it if it is not already, writes a fresh nonce Secret and points the fetch container at it, so the resumed pod starts with the new nonce.
   The labels are only as trustworthy as the namespace's writers, since whoever can create claims can also label them.
   A handoff is recorded on the handle only after a collection (step 4), so on a Sandbox found after a restart a missing record does not show that an existing pod holds no work.
   A Sandbox stored with a workspace claim is kept even without a recorded handoff, since its volume may already hold a turn's files whose record never landed; whether it has a claim is read from the stored Sandbox, because `-workspace-claim-size` may have been set to `0` after it was created.
   A pod built before the fetch container was pointed at the new Secret presents a nonce the dispatcher does not hold and is refused.
   Any failed read while resolving such a Sandbox fails the handoff.
3. The dispatcher waits for the claim's Sandbox to be Ready (on the claim path) and its pod (named by the Sandbox's `agents.x-k8s.io/pod-name` annotation or after the Sandbox, controlled by the Sandbox, created no earlier than the Sandbox's last resume, not terminating) to be Running, then records a work item keyed by the pod UID.
4. The pod's `fetch` container calls `GET /work-item`; the dispatcher acks the work item only after that call succeeds, and stamps `anthropic.com/last-active` on the claim. If the pod never asks within the handoff wait, the work item is dropped and the item is left for the queue to redeliver. The poll's reclaim window is twice the handoff wait, and a redelivered item whose pod still holds it is acked at once. The work id is the session id, and the API queues the item again on a message to a session whose worker has exited, so once the pod's worker is gone the same id is handed off afresh, resuming the suspended Sandbox.
   The handoff (the pod's UID and its worker's restart count) is recorded on the claim only after the pod collected the item, so a claim never records a handoff that did not take.
   The ack waits for that record: an acked item never comes again, and a dispatcher restarted with the claim unrecorded would judge the pod that holds the token stale and suspend it mid-turn.
   A pod that already collected a work item is never given another: its worker still runs that item or has exited without running another, so a new item is left for the pod that follows the suspend.
5. The dispatcher watches the pod's `worker` container. When it exits after the handoff (a restart, or a terminated state), the dispatcher asks the API about the session: ended or gone, and the claim is deleted with its Sandbox, pod and volume; otherwise the claim is stamped `anthropic.com/last-active` and the Sandbox suspended, which deletes the pod and keeps the volume.

At most `-max-concurrent-handoffs` sessions are provisioned at a time; the loop does not poll while that many are in flight.

## HTTPS routes

Routes are exact-path, exact-method. `GET /healthz` is unauthenticated and answers 200.
`GET /work-item` authenticates by the path's identity model.
On the claim path it verifies the bearer with a Kubernetes TokenReview for audience `cma-dispatcher`: the token must verify for that audience, belong to `system:serviceaccount:<namespace>:<sandbox service account>`, and carry `authentication.kubernetes.io/pod-uid`.
On the direct path it reads the `X-CMA-Assignment-Nonce` header and accepts the request only when the nonce matches a live sandbox (constant-time compare), the request's TCP peer address is that sandbox's pod's address, and the pod is observed Running; a deleted pod or a changed address is refused, and every ambiguity fails closed.
Nothing but the resolved pod UID selects the work item.
It returns `{"session_id","work_id","secret","base_url","environment_id"}`, `secret` being the work queue's secret payload verbatim: 404 means nothing is assigned to the pod yet and the caller should retry; 410 means the pod's work item is closed and it must not expect another. The same pod, identified by its verified token, gets the same work item again until the dispatcher closes it, which happens when the pod's worker exits or the pod is gone. The work item counts as collected only once the response has been written to the connection; a failed write keeps it for the retry.

## Sweep

Every sweep interval the dispatcher asks the API about each managed claim's session and deletes the claim, running pod included, when the API answers 404 `not_found_error` with the message `Session not found: <id>`, or `terminated`.
Any other answer keeps the claim: a rejected key, an outage, or any other 404, such as the page of a proxy in front of the API or the API's answer to an organization without the beta.
With `-retention-days N`, a suspended claim whose `anthropic.com/last-active` annotation is older than N days is deleted too; a claim without a parsable annotation is never counted as old.
A session whose handoff is in flight is left alone by both rules, and a handoff that resumes a suspended sandbox stamps `anthropic.com/last-active` first.

## By path and API version

The API version sets how a Sandbox is suspended: `spec.operatingMode` (`Suspended` / `Running`) on `v1beta1`, `spec.replicas` (`0` / `1`) on `v1alpha1`.
Under `-api-version auto` the dispatcher takes `v1beta1` when the cluster serves `sandboxes` and `sandboxtemplates` at that version, `v1alpha1` when it serves both at that one, and otherwise does not start.
It asks once, at start, so a dispatcher that took `v1alpha1` needs a restart when the cluster stops serving it.
`auto` needs `-claim-mode`, so that an upgrade of the cluster cannot change the path.

On the claim path, which exists on `v1beta1` alone, the dispatcher creates a SandboxClaim naming `spec.warmPoolRef`.
On the direct path it uses no warm pool. It creates a running Sandbox from the template with `shutdownPolicy: Retain`, the fetch container reading a fresh nonce Secret owned by the Sandbox.
The add-on's `v1alpha1` SandboxTemplate schema stores no `volumeClaimTemplates`, so the dispatcher copies none from the template at either version; the Sandbox schema does store them, so the dispatcher writes its own `workspace` claim (`-workspace-claim-size`, 10 GiB by default, from `-workspace-storage-class` or the cluster default) onto each Sandbox, and the controller creates a PVC owned by the Sandbox and binds it to the worker's mount by name. That PVC survives a suspend and is rebound on resume, and goes with the Sandbox on delete. A template that defines its own `workspace` volume keeps it. With `-workspace-claim-size 0` the mount is backed by an explicit emptyDir instead, and `/workspace` dies with the suspended pod.
The Sandbox carries the same `anthropic.com/session-id` and handoff annotations a claim would, so the loop treats it as its own session handle.

## Preflight checks

The claim path's checks:

1. `agents.x-k8s.io/<version>` serves `sandboxes` and `extensions.agents.x-k8s.io/<version>` serves `sandboxclaims`, `sandboxtemplates`, `sandboxwarmpools`.
2. The SandboxWarmPool's `sandboxTemplateRef` names the SandboxTemplate the next checks inspect, since session pods come from the pool's template.
3. The SandboxTemplate's `runtimeClassName` resolves to a RuntimeClass whose handler is `runsc` or `gvisor` (gVisor) or a Kata handler.
4. The SandboxTemplate, as the cluster stores it, carries `networkPolicyManagement: Unmanaged`.
5. The pod leaves `shareProcessNamespace` unset or false. The pod sets `automountServiceAccountToken: false`. The SandboxTemplate has a `fetch` container that mounts the projected token volume and a `worker` container. No container reads a Secret of type `kubernetes.io/service-account-token`. No other container, init containers included, mounts that volume or the CA, under any volume name, or sets any of `CMA_DISPATCHER_URL`, `CMA_SA_TOKEN_FILE`, `CMA_CA_FILE`.
6. Network policy enforcement: not implemented in this version; the check fails with that sentence unless `-skip-network-probe` turns it into a warning. Verify by hand that a sandbox pod cannot reach another sandbox pod, `169.254.169.254` or the cluster's API server and can reach the dispatcher at the `-service-host` value.
7. Each volume claim template's StorageClass (or the cluster default) exists; `Retain` is a warning.
8. The namespace carries `pod-security.kubernetes.io/enforce: restricted`.
9. The dispatcher Deployment has `replicas: 1` and strategy `Recreate`.
10. `work/stats` succeeds with the environment key.
11. The dispatcher ServiceAccount is allowed each verb below and may create TokenReviews (checked with SubjectAccessReviews).

On the direct path the checks differ in these ways:

- The API check requires only `sandboxes` and `sandboxtemplates`.
- The warm-pool check is dropped.
- The token/fetch check (5) becomes a check of the template. The pod leaves `shareProcessNamespace` unset or false. The pod sets `automountServiceAccountToken: false`. The template has `fetch` and `worker` containers. No volume projects a service-account token, ClusterTrustBundle or PodCertificate. No volume uses a hostPath. Every volume is an emptyDir, configMap, secret or persistentVolumeClaim volume, or a projected volume with a configMap or secret source. Every container, init containers included, has a cpu and a memory limit. No container carries the environment key as an env of that name, a valueFrom, an envFrom, or a mounted Secret or ConfigMap. A Secret or ConfigMap the check cannot read counts as carrying it. No container reads a Secret of type `kubernetes.io/service-account-token` by mount, envFrom or env valueFrom. A Secret the check cannot read counts as one. No container but `fetch` sets any of `CMA_DISPATCHER_URL`, `CMA_SA_TOKEN_FILE`, `CMA_CA_FILE`.
- The storage-class check (7) becomes a check of how `/workspace` is backed. A template `workspace` volume backed by a persistentVolumeClaim passes. A template `workspace` volume with any other source warns that a suspend discards `/workspace`. That warning stands even with a workspace claim size configured. With no template `workspace` volume and a workspace claim size configured, the claim's StorageClass (or the cluster default) must exist. `Retain` is a warning. With neither, a warning says an emptyDir backs `/workspace` and a suspend discards it.
- The Sandbox the dispatcher would create from the template, nonce Secret reference included, passes a dry-run create. No field may be dropped by the served schema.
- The RBAC check drops TokenReview.

## RBAC the binary needs

Namespaced Role, claim path:

| API group | resource | verbs |
|---|---|---|
| `extensions.agents.x-k8s.io` | `sandboxclaims` | create, get, list, watch, delete, patch |
| `extensions.agents.x-k8s.io` | `sandboxwarmpools` | get |
| `agents.x-k8s.io` | `sandboxes` | get, list, watch, patch |
| `""` | `pods` | get, list, watch |

Plus a ClusterRoleBinding to `system:auth-delegator` for TokenReview.
On the direct path the dispatcher instead needs `sandboxes` create, get, list, watch, patch, delete, `sandboxtemplates` get, `secrets` create, and no SandboxClaim, warm-pool, or TokenReview access.
The chart's Role carries the claim path's grants, and only `platform: gke` adds the direct path's, so the upstream installs never hold verbs they do not use.
`create` is the only Secrets verb: the dispatcher writes each sandbox's nonce Secret once and can never read, change, or delete one, and each nonce Secret is garbage-collected through its ownerReference to its Sandbox.
Because the dispatcher cannot delete Secrets, each re-arm after a restart leaves the Sandbox's earlier nonce Secret in place until the Sandbox itself is deleted.
`patch` on the session handle is for the `anthropic.com/last-active` annotation; `patch` on `sandboxes` suspends and resumes; `watch` on `pods` is how a worker's exit is seen.
